# ⚠️ This is a Mirror Repository

This repository is an automated mirror of the `base-action` directory from [anthropics/claude-code-action](https://github.com/anthropics/claude-code-action).

**Do not submit PRs or issues to this repository.** Instead, please contribute to the main repository:

- 🐛 [Report issues](https://github.com/anthropics/claude-code-action/issues)
- 🔧 [Submit pull requests](https://github.com/anthropics/claude-code-action/pulls)
- 📖 [View documentation](https://github.com/anthropics/claude-code-action#readme)

---
# Claude Code Base Action

This GitHub Action allows you to run [Claude Code](https://www.anthropic.com/claude-code) within your GitHub Actions workflows. You can use this to build any custom workflow on top of Claude Code.

For simply tagging @claude in issues and PRs out of the box, [check out the Claude Code action and GitHub app](https://github.com/anthropics/claude-code-action).

## Trust model

This action is a thin wrapper that installs and runs Claude Code with the inputs you provide. It does **not** enforce any trust boundaries on its own. Running this action in a directory is equivalent to running Claude Code in that directory — Claude reads project-level configuration (`.claude/`, `CLAUDE.md`, `.mcp.json`, etc.) from the working directory, and the action's own setup steps run from there as well.

**The caller is responsible for ensuring the working directory and prompt are trusted.** If your workflow processes untrusted input (issues, fork pull requests, external comments), use [`anthropics/claude-code-action`](https://github.com/anthropics/claude-code-action) instead — it provides actor permission checks, restores project configuration from the base ref in PR contexts, and is the supported path for those scenarios.

See [Claude Code's security documentation](https://docs.anthropic.com/en/docs/claude-code/security) and the [GitHub Actions guidance on `pull_request_target`](https://securitylab.github.com/research/github-actions-preventing-pwn-requests/) for background.

## Usage

Add the following to your workflow file:

```yaml
# Using a direct prompt
- name: Run Claude Code with direct prompt
  uses: anthropics/claude-code-base-action@beta
  with:
    prompt: "Your prompt here"
    claude_args: '--allowedTools "Bash(git:*),Read,Glob,Grep"'
    anthropic_api_key: ${{ secrets.ANTHROPIC_API_KEY }}

# Or using a prompt from a file
- name: Run Claude Code with prompt file
  uses: anthropics/claude-code-base-action@beta
  with:
    prompt_file: "/path/to/prompt.txt"
    claude_args: '--allowedTools "Bash(git:*),Read,Glob,Grep"'
    anthropic_api_key: ${{ secrets.ANTHROPIC_API_KEY }}

# Or limiting the conversation turns
- name: Run Claude Code with limited turns
  uses: anthropics/claude-code-base-action@beta
  with:
    prompt: "Your prompt here"
    claude_args: |
      --allowedTools "Bash(git:*),Read,Glob,Grep"
      --max-turns 5
    anthropic_api_key: ${{ secrets.ANTHROPIC_API_KEY }}

# Using custom system prompts
- name: Run Claude Code with custom system prompt
  uses: anthropics/claude-code-base-action@beta
  with:
    prompt: "Build a REST API"
    claude_args: |
      --system-prompt "You are a senior backend engineer. Focus on security, performance, and maintainability."
      --allowedTools "Bash(git:*),Read,Glob,Grep"
    anthropic_api_key: ${{ secrets.ANTHROPIC_API_KEY }}

# Or appending to the default system prompt
- name: Run Claude Code with appended system prompt
  uses: anthropics/claude-code-base-action@beta
  with:
    prompt: "Create a database schema"
    claude_args: |
      --append-system-prompt "After writing code, be sure to code review yourself."
      --allowedTools "Bash(git:*),Read,Glob,Grep"
    anthropic_api_key: ${{ secrets.ANTHROPIC_API_KEY }}

# Using custom environment variables
- name: Run Claude Code with custom environment variables
  uses: anthropics/claude-code-base-action@beta
  with:
    prompt: "Deploy to staging environment"
    settings: |
      {
        "env": {
          "ENVIRONMENT": "staging",
          "API_URL": "https://api-staging.example.com",
          "DEBUG": "true"
        }
      }
    claude_args: '--allowedTools "Bash(git:*),Read,Glob,Grep"'
    anthropic_api_key: ${{ secrets.ANTHROPIC_API_KEY }}

# Using fallback model for handling API errors
- name: Run Claude Code with fallback model
  uses: anthropics/claude-code-base-action@beta
  with:
    prompt: "Review and fix TypeScript errors"
    claude_args: |
      --model "claude-opus-4-1-20250805"
      --fallback-model "claude-sonnet-4-20250514"
      --allowedTools "Bash(git:*),Read,Glob,Grep"
    anthropic_api_key: ${{ secrets.ANTHROPIC_API_KEY }}

# Using OAuth token instead of API key
- name: Run Claude Code with OAuth token
  uses: anthropics/claude-code-base-action@beta
  with:
    prompt: "Update dependencies"
    claude_args: '--allowedTools "Bash(git:*),Read,Glob,Grep"'
    claude_code_oauth_token: ${{ secrets.CLAUDE_CODE_OAUTH_TOKEN }}
```

### Workload Identity Federation

Instead of a static API key or OAuth token, you can authenticate via [Workload Identity Federation](https://platform.claude.com/docs/en/manage-claude/workload-identity-federation): the action fetches the workflow's GitHub OIDC token and the Claude Code CLI exchanges it for a short-lived access token. Requires the `id-token: write` permission on the job:

```yaml
permissions:
  contents: read
  id-token: write

steps:
  - name: Run Claude Code with workload identity federation
    uses: anthropics/claude-code-base-action@beta
    with:
      prompt: "Your prompt here"
      anthropic_federation_rule_id: fdrl_xxxxxxxxxxxx
      anthropic_organization_id: 00000000-0000-0000-0000-000000000000
      anthropic_service_account_id: svac_xxxxxxxxxxxx
```

Do not set `anthropic_api_key` or `claude_code_oauth_token` alongside the federation inputs — a static credential takes precedence and federation will not be used.

## Inputs

| Input                            | Description                                                                                                             | Required | Default       |
| -------------------------------- | ----------------------------------------------------------------------------------------------------------------------- | -------- | ------------- |
| `prompt`                         | The prompt to send to Claude Code                                                                                       | No\*     | `''`          |
| `prompt_file`                    | Path to a file containing the prompt to send to Claude Code                                                             | No\*     | `''`          |
| `settings`                       | Claude Code settings as a JSON string or path to a settings JSON file                                                   | No       | `''`          |
| `claude_args`                    | Additional arguments to pass directly to the Claude CLI                                                                 | No       | `''`          |
| `anthropic_api_key`              | Anthropic API key for direct Anthropic API authentication                                                               | No       | `''`          |
| `claude_code_oauth_token`        | Claude Code OAuth token as an alternative to an Anthropic API key                                                       | No       | `''`          |
| `anthropic_federation_rule_id`   | Workload identity federation rule ID (fdrl\_...). Requires `id-token: write` permission                                 | No       | `''`          |
| `anthropic_organization_id`      | Anthropic organization UUID used for workload identity federation                                                       | No       | `''`          |
| `anthropic_service_account_id`   | Service account ID (svac\_...) the federated token acts as                                                              | No       | `''`          |
| `anthropic_workspace_id`         | Workspace ID (wrkspc\_...) for federation                                                                               | No       | `''`          |
| `anthropic_oidc_audience`        | Audience for the GitHub OIDC token request                                                                              | No       | `''`          |
| `use_bedrock`                    | Use Amazon Bedrock with OIDC authentication                                                                             | No       | `'false'`     |
| `use_vertex`                     | Use Google Vertex AI with OIDC authentication                                                                           | No       | `'false'`     |
| `use_foundry`                    | Use Microsoft Foundry with OIDC authentication                                                                          | No       | `'false'`     |
| `use_node_cache`                 | Enable Node.js dependency caching for projects with lock files                                                          | No       | `'false'`     |
| `path_to_claude_code_executable` | Path to a custom Claude Code executable. A name without a slash is looked up on `PATH` only                             | No       | `''`          |
| `path_to_bun_executable`         | Path to a custom Bun executable                                                                                         | No       | `''`          |
| `show_full_output`               | Show full JSON output (⚠️ May expose secrets - see [security docs](../docs/security.md#️-full-output-security-warning)) | No       | `'false'`\*\* |
| `plugins`                        | Newline-separated Claude Code plugin names to install                                                                   | No       | `''`          |
| `plugin_marketplaces`            | Newline-separated plugin marketplace Git URLs to install                                                                | No       | `''`          |

\*Either `prompt` or `prompt_file` must be provided, but not both.

\*\*`show_full_output` is automatically enabled when GitHub Actions debug mode is active. See [security documentation](../docs/security.md#️-full-output-security-warning) for important security considerations.

## Outputs

| Output              | Description                                                                                       |
| ------------------- | ------------------------------------------------------------------------------------------------- |
| `conclusion`        | Execution status of Claude Code ('success' or 'failure')                                          |
| `execution_file`    | Path to the JSON file containing Claude Code execution log                                        |
| `structured_output` | JSON string containing structured output fields when `--json-schema` is provided in `claude_args` |
| `session_id`        | The Claude Code session ID that can be used with `--resume` to continue this conversation         |

## Environment Variables

The following environment variables can be used to configure the action:

| Variable       | Description                                           | Default |
| -------------- | ----------------------------------------------------- | ------- |
| `NODE_VERSION` | Node.js version to use (e.g., '18.x', '20.x', '22.x') | '18.x'  |

Example usage:

```yaml
- name: Run Claude Code with Node.js 20
  uses: anthropics/claude-code-base-action@beta
  env:
    NODE_VERSION: "20.x"
  with:
    prompt: "Your prompt here"
    anthropic_api_key: ${{ secrets.ANTHROPIC_API_KEY }}
```

## Custom Environment Variables

You can pass custom environment variables to Claude Code through the `env` object in `settings`:

```yaml
- name: Deploy with custom environment
  uses: anthropics/claude-code-base-action@beta
  with:
    prompt: "Deploy the application to the staging environment"
    settings: |
      {
        "env": {
          "ENVIRONMENT": "staging",
          "API_BASE_URL": "https://api-staging.example.com",
          "DATABASE_URL": "${{ secrets.STAGING_DB_URL }}",
          "DEBUG": "true",
          "LOG_LEVEL": "debug"
        }
      }
    claude_args: '--allowedTools "Bash(git:*),Read,Glob,Grep"'
    anthropic_api_key: ${{ secrets.ANTHROPIC_API_KEY }}
```

The `settings` input accepts either inline JSON or a path to a settings JSON file. Values in the `env` object are available during the Claude Code session and can reference GitHub secrets.

## Using Settings Configuration

You can provide Claude Code settings configuration in two ways:

### Option 1: Settings Configuration File

Provide a path to a JSON file containing Claude Code settings:

```yaml
- name: Run Claude Code with settings file
  uses: anthropics/claude-code-base-action@beta
  with:
    prompt: "Your prompt here"
    settings: "path/to/settings.json"
    claude_args: '--allowedTools "Bash(git:*),Read,Glob,Grep"'
    anthropic_api_key: ${{ secrets.ANTHROPIC_API_KEY }}
```

### Option 2: Inline Settings Configuration

Provide the settings configuration directly as a JSON string:

```yaml
- name: Run Claude Code with inline settings
  uses: anthropics/claude-code-base-action@beta
  with:
    prompt: "Your prompt here"
    settings: |
      {
        "model": "claude-opus-4-1-20250805",
        "env": {
          "DEBUG": "true",
          "API_URL": "https://api.example.com"
        },
        "permissions": {
          "allow": ["Bash", "Read"],
          "deny": ["WebFetch"]
        },
        "hooks": {
          "PreToolUse": [{
            "matcher": "Bash",
            "hooks": [{
              "type": "command",
              "command": "echo Running bash command..."
            }]
          }]
        }
      }
    claude_args: '--allowedTools "Bash(git:*),Read,Glob,Grep"'
    anthropic_api_key: ${{ secrets.ANTHROPIC_API_KEY }}
```

The settings file supports all Claude Code settings options including:

- `model`: Override the default model
- `env`: Environment variables for the session
- `permissions`: Tool usage permissions
- `hooks`: Pre/post tool execution hooks
- `includeCoAuthoredBy`: Include co-authored-by in git commits
- And more...

**Note**: The `enableAllProjectMcpServers` setting is always set to `true` by this action to ensure MCP servers work correctly.

## Using MCP Config

You can provide MCP configuration in two ways:

### Option 1: MCP Configuration File

Provide a path to a JSON file containing MCP configuration:

```yaml
- name: Run Claude Code with MCP config file
  uses: anthropics/claude-code-base-action@beta
  with:
    prompt: "Your prompt here"
    claude_args: |
      --mcp-config "path/to/mcp-config.json"
      --allowedTools "Bash(git:*),Read,Glob,Grep"
    anthropic_api_key: ${{ secrets.ANTHROPIC_API_KEY }}
```

### Option 2: Inline MCP Configuration

Provide the MCP configuration directly as a JSON string:

```yaml
- name: Run Claude Code with inline MCP config
  uses: anthropics/claude-code-base-action@beta
  with:
    prompt: "Your prompt here"
    claude_args: >-
      --mcp-config '{"mcpServers":{"server-name":{"command":"node","args":["./server.js"],"env":{"API_KEY":"your-api-key"}}}}'
      --allowedTools "Bash(git:*),Read,Glob,Grep"
    anthropic_api_key: ${{ secrets.ANTHROPIC_API_KEY }}
```

The MCP config file should follow this format:

```json
{
  "mcpServers": {
    "server-name": {
      "command": "node",
      "args": ["./server.js"],
      "env": {
        "API_KEY": "your-api-key"
      }
    }
  }
}
```

You can combine MCP config with other inputs like allowed tools:

```yaml
# Using multiple inputs together
- name: Run Claude Code with MCP and custom tools
  uses: anthropics/claude-code-base-action@beta
  with:
    prompt: "Access the custom MCP server and use its tools"
    claude_args: |
      --mcp-config "mcp-config.json"
      --allowedTools "Bash(git:*),Read,mcp__server-name__custom_tool"
    anthropic_api_key: ${{ secrets.ANTHROPIC_API_KEY }}
```

## Example: PR Code Review

```yaml
name: Claude Code Review

on:
  pull_request:
    types: [opened, synchronize]

jobs:
  code-review:
    runs-on: ubuntu-latest
    steps:
      - name: Checkout code
        uses: actions/checkout@v6
        with:
          fetch-depth: 0

      - name: Run Code Review with Claude
        id: code-review
        uses: anthropics/claude-code-base-action@beta
        with:
          prompt: "Review the PR changes. Focus on code quality, potential bugs, and performance issues. Suggest improvements where appropriate. Write your review as markdown text."
          claude_args: '--allowedTools "Bash(git diff --name-only HEAD~1),Bash(git diff HEAD~1),Read,Glob,Grep,Write"'
          anthropic_api_key: ${{ secrets.ANTHROPIC_API_KEY }}

      - name: Extract and Comment PR Review
        if: steps.code-review.outputs.conclusion == 'success'
        uses: actions/github-script@v7
        with:
          github-token: ${{ secrets.GITHUB_TOKEN }}
          script: |
            const fs = require('fs');
            const executionFile = '${{ steps.code-review.outputs.execution_file }}';
            const executionLog = JSON.parse(fs.readFileSync(executionFile, 'utf8'));

            // Extract the review content from the execution log.
            // The SDK writes top-level events with `type`; assistant text is nested
            // under `message.content`.
            let review = '';

            // Prefer the final result event when it is available.
            for (let i = executionLog.length - 1; i >= 0; i--) {
              const entry = executionLog[i];
              if (entry?.type === 'result' && typeof entry.result === 'string') {
                review = entry.result;
                break;
              }
            }

            // Fallback to the last assistant text block if no result event was written.
            if (!review) {
              for (let i = executionLog.length - 1; i >= 0; i--) {
                const entry = executionLog[i];
                if (entry?.type !== 'assistant' || !Array.isArray(entry.message?.content)) {
                  continue;
                }

                review = entry.message.content
                  .filter((block) => block?.type === 'text' && typeof block.text === 'string')
                  .map((block) => block.text)
                  .join('\n');

                if (review) {
                  break;
                }
              }
            }

            if (review) {
              github.rest.issues.createComment({
                issue_number: context.issue.number,
                owner: context.repo.owner,
                repo: context.repo.repo,
                body: "## Claude Code Review\n\n" + review + "\n\n*Generated by Claude Code*"
              });
            }
```

For typed automation output, prefer passing `--json-schema` in `claude_args`
and reading `steps.<id>.outputs.structured_output` instead of parsing the full
execution log.

Check out additional examples in [`./examples`](./examples).

## Using Cloud Providers

You can authenticate with Claude using any of these methods:

1. Direct Anthropic API (default) - requires API key or OAuth token
2. Amazon Bedrock - requires OIDC authentication and automatically uses cross-region inference profiles
3. Google Vertex AI - requires OIDC authentication

**Note**:

- Bedrock and Vertex use OIDC authentication exclusively
- AWS Bedrock automatically uses cross-region inference profiles for certain models
- For cross-region inference profile models, you need to request and be granted access to the Claude models in all regions that the inference profile uses
- The Bedrock API endpoint URL is automatically constructed using the AWS_REGION environment variable (e.g., `https://bedrock-runtime.us-west-2.amazonaws.com`)
- You can override the Bedrock API endpoint URL by setting the `ANTHROPIC_BEDROCK_BASE_URL` environment variable

### Model Configuration

Use provider-specific model names based on your chosen provider:

```yaml
# For direct Anthropic API (default)
- name: Run Claude Code with Anthropic API
  uses: anthropics/claude-code-base-action@beta
  with:
    prompt: "Your prompt here"
    claude_args: "--model claude-3-7-sonnet-20250219"
    anthropic_api_key: ${{ secrets.ANTHROPIC_API_KEY }}

# For Amazon Bedrock (requires OIDC authentication)
- name: Configure AWS Credentials (OIDC)
  uses: aws-actions/configure-aws-credentials@v4
  with:
    role-to-assume: ${{ secrets.AWS_ROLE_TO_ASSUME }}
    aws-region: us-west-2

- name: Run Claude Code with Bedrock
  uses: anthropics/claude-code-base-action@beta
  with:
    prompt: "Your prompt here"
    claude_args: "--model anthropic.claude-3-7-sonnet-20250219-v1:0"
    use_bedrock: "true"

# For Google Vertex AI (requires OIDC authentication)
- name: Authenticate to Google Cloud
  uses: google-github-actions/auth@v2
  with:
    workload_identity_provider: ${{ secrets.GCP_WORKLOAD_IDENTITY_PROVIDER }}
    service_account: ${{ secrets.GCP_SERVICE_ACCOUNT }}

- name: Run Claude Code with Vertex AI
  uses: anthropics/claude-code-base-action@beta
  with:
    prompt: "Your prompt here"
    claude_args: "--model claude-3-7-sonnet@20250219"
    use_vertex: "true"
```

## Example: Using OIDC Authentication for AWS Bedrock

This example shows how to use OIDC authentication with AWS Bedrock:

```yaml
- name: Configure AWS Credentials (OIDC)
  uses: aws-actions/configure-aws-credentials@v4
  with:
    role-to-assume: ${{ secrets.AWS_ROLE_TO_ASSUME }}
    aws-region: us-west-2

- name: Run Claude Code with AWS OIDC
  uses: anthropics/claude-code-base-action@beta
  with:
    prompt: "Your prompt here"
    use_bedrock: "true"
    claude_args: |
      --model "anthropic.claude-3-7-sonnet-20250219-v1:0"
      --allowedTools "Bash(git:*),Read,Glob,Grep"
```

## Example: Using OIDC Authentication for GCP Vertex AI

This example shows how to use OIDC authentication with GCP Vertex AI:

```yaml
- name: Authenticate to Google Cloud
  uses: google-github-actions/auth@v2
  with:
    workload_identity_provider: ${{ secrets.GCP_WORKLOAD_IDENTITY_PROVIDER }}
    service_account: ${{ secrets.GCP_SERVICE_ACCOUNT }}

- name: Run Claude Code with GCP OIDC
  uses: anthropics/claude-code-base-action@beta
  with:
    prompt: "Your prompt here"
    use_vertex: "true"
    claude_args: |
      --model "claude-3-7-sonnet@20250219"
      --allowedTools "Bash(git:*),Read,Glob,Grep"
```

## Security Best Practices

**⚠️ IMPORTANT: Never commit API keys directly to your repository! Always use GitHub Actions secrets.**

To securely use your Anthropic API key:

1. Add your API key as a repository secret:

   - Go to your repository's Settings
   - Navigate to "Secrets and variables" → "Actions"
   - Click "New repository secret"
   - Name it `ANTHROPIC_API_KEY`
   - Paste your API key as the value

2. Reference the secret in your workflow:
   ```yaml
   anthropic_api_key: ${{ secrets.ANTHROPIC_API_KEY }}
   ```

**Never do this:**

```yaml
# ❌ WRONG - Exposes your API key
anthropic_api_key: "sk-ant-..."
```

**Always do this:**

```yaml
# ✅ CORRECT - Uses GitHub secrets
anthropic_api_key: ${{ secrets.ANTHROPIC_API_KEY }}
```

This applies to all sensitive values including API keys, access tokens, and credentials.
We also recommend that you always use short-lived tokens when possible

## License

This project is licensed under the MIT License—see the LICENSE file for details.
